# Mods

A mod is a Claude Code plugin whose behaviour lives in a hooks module: one
`register(on, options)` entry that hooks the engine's events as functions
`($, e, next)`. These seven ship inside Claude Code; this folder is their
source, published as it is built into the binary.

| Mod | What it does | Seated |
| --- | --- | --- |
| [`sec-default`](sec-default) | Keeps an organization's classic hooks, prompt content, managed settings, tool policy, permission rules and pinned environment out of reach of the plugins a person installs, and keeps those plugins from running the model's call before it is allowed. | Outermost, on a machine with managed settings or a managed-mcp.json, for a Team or Enterprise organization, or wherever the HIPAA mod is on (right behind it), and from then on for the session, unless managed `prependPlugins` says otherwise |
| [`diff`](diff) | `/diff`: the session's uncommitted changes in a pane beside the transcript, file by file with their hunks, refreshed as Claude edits files and runs commands. | Built in |
| [`telemetry`](telemetry) | Hooks `$.telemetry`'s two events (`log`, `mark`), adding the noun in the `engine.create` fold where the engine has none, so a built-in or official plugin can record an event as a first-party analytics row, sent in batches; refuses other installed plugins' rows and marks; sends nothing wherever Claude Code's analytics are off. | Built in |
| [`agents-md`](agents-md) | `AGENTS.md` as project instructions, by one option: loaded where the project has no `CLAUDE.md` of its own (`claude-md-or-agents-md`, the default) or beside it (`claude-md-and-agents-md`), placed and framed exactly as the engine places `CLAUDE.md`, nested ones on a `Read`; or the project's and the person's instruction files dropped and the organization's kept (`managed-only`); or `CLAUDE.md` alone, as the engine reads it (`claude-md`). | Built in |
| [`privacy`](privacy) | Refuses a shell, file, web fetch or MCP call that holds the signed-in account's or git's email address beside a word that declares who is calling, with no prompt, so the address does not go out as a client's identity; refuses a `user`-tier plugin's own `$.session.identity()`. | Built in |
| [`hipaa-default`](hipaa-default) | Refuses a plugin's or a settings hook's own call to an MCP or connector tool that an administrator blocked, or to any tool, file or process where a managed deny rule covers the call, with no prompt, unless it is the organization's. | First of all, for an organization under HIPAA, unless managed `enabledPlugins` turns it off |
| [`easel`](easel) | Draws charts in the transcript: a chart tool for Claude, and automatic charts under MCP results that are metrics over time. | Built in |

Each folder is a complete plugin: `.claude-plugin/plugin.json`, a
`hooks/hooks.json` naming the module, and TypeScript under `hooks/` typed
against the plugin API's declarations (`import type … from 'claude-code'`),
kept here in `types/`. To read one running from source:

    claude --plugin-dir mods/diff

## Testing

A mod's tests are in its `tests/` folder, and run with

    claude plugin test mods/diff

A test gets the engine's own `$` and a plugin's `on`. Each call on `$` is one
the engine makes, through every hook of the mod loaded as it ships. The hooks
the test registers with `on` sit beneath the mod, where the rest of the world
would be, and nothing is beneath them: a call they leave unanswered throws,
naming its event. `ui.render` answers, with the node Claude Code draws.

A test file is named for what it covers under `hooks/` (`register.test.ts`
beside `hooks/register.ts`, `git.test.ts` beside `hooks/git/`), and holds its
imports, the tier the mod loads in, and one `describe` titled with that name;
what several tests share sits under `tests/fixtures/`, one export a file.

```ts
import { describe, expect, mock, test, tier } from 'claude-code/testing'

tier('builtin')

describe('register', () => {
  test('outside a git repository /diff says so, opens nothing', async ($, on) => {
    const opened: string[] = []
    mock.clock(on)
    on('session.start', ($, e) => ({ cwd: e.cwd }))
    on('command.register', ($, e) => ({ value: { command: e.name } }))
    on('process.run', () => ({
      value: {
        exitCode: 128,
        stdout: '',
        stderr: 'fatal: not a git repository',
        isStdoutTruncated: false,
        isStderrTruncated: false,
      },
    }))
    on('ui.open', ($, e, next) => {
      opened.push(e.id)
      return next(e)
    })

    await $.session.start({ surface: 'terminal', isInteractive: true, cwd: '/work' })
    const { text } = await $.command.run({
      command: 'diff',
      args: '',
      origin: { kind: 'composer' },
      presentation: { isFullscreen: true, columns: 160 },
    })

    expect(text).toContain("isn't in a git repository")
    expect(opened).toEqual([])
  })
})
```

The kit's `mock` answers the world beneath the mod from memory, noun by noun,
each member a plain function over `on` registering hooks where the test calls
it: `mock.env(on, variables)` for `$.env`, `mock.store(on, entries)` for
`$.store`, and `mock.clock(on)` for `$.clock`, whose `advance(ms)` resolves
every wait the mod asked for (`$.clock.sleep`, `after`, `every`) as the clock
crosses it. To see what a dispatch does before it answers, start it
unawaited, `await clock.settle()`, then look: the clock stays where it was.
`$.ui.press({ plugin, key })` presses a `Button` the test rendered, as a
click in the terminal does.

`types/claude-code.d.ts` is generated, the same text byte for byte as the
declarations embedded in the engine. It holds no tool table, so a tool's input
is untyped here and a hook that reads, say, a Read's `file_path` narrows it.

## Composing mods: noun contracts

A mod that adds a noun to `$` in the `engine.create` fold owns that noun's
types, and keeps them in one place: its `types/index.d.ts`, a declaration
file with no imports that exports the types the noun is made of, each named
for the noun, and declares the noun on `EngineInterface` in `claude-code`
(`telemetry/types/index.d.ts` exports `Telemetry`, `TelemetryLogEntry`,
`TelemetryMarkEntry` and the rest, and declares `$.telemetry`).

- The contract is the mod's only declaration of the noun; an engine that has
  the noun too declares its own in `claude-code.d.ts`. The mod's own hooks
  import its types from the folder (`import type { Telemetry } from
  '../types'`), and the value its `engine.create` hook returns is checked
  against `EngineInterface['telemetry']`, so the implementation cannot drift
  from what callers read.
- A mod that calls another's noun reads the same file and never copies it:
  `mods/tsconfig.json` includes `*/types/**/*.d.ts`, so `$.telemetry.log(…)`
  in `diff` types against `telemetry`'s contract as it stands, and a helper
  that must name one of its types imports it from that folder by path.
- A test of a mod that calls another's noun seats a provider for it, an inline
  plugin whose `engine.create` hook adds the noun, and answers the calls the
  way it answers the engine's: `on('telemetry.log', ($, e) => ({ value:
  undefined }))` runs above the provider's own method, its `e` typed by the
  engine's event where `claude-code.d.ts` declares one, as it does here, else
  by the contract. With no provider loaded the `$` build refuses the hook, naming the
  noun nobody provides.

A plugin outside this repository that depends on a mod's noun lists that mod
under `dependencies` in its `plugin.json`: the engine lays the mod's contract
beside `claude-code/` in the plugin's `.claude-plugin/types`.

These mods are not listed in this repository's marketplace; the copies that
matter are the ones already in your Claude Code.
